# iMessage

Connect iMessage to your Claude Code assistant. Reads `~/Library/Messages/chat.db` directly for history, search, and new-message detection; sends via AppleScript to Messages.app. No external server, no background process to keep alive.

macOS only.

## Quick setup
> Default: text yourself. Other senders are dropped silently (no auto-reply) until you allowlist them. See [ACCESS.md](./ACCESS.md) for groups and multi-user setups.

**1. Grant Full Disk Access.**

`chat.db` is protected by macOS TCC. The first time the server reads it, macOS pops a prompt asking if your terminal can access Messages — click **Allow**. The prompt names whatever app launched bun (Terminal.app, iTerm, Ghostty, your IDE).

If you click Don't Allow, or the prompt never appears, grant it manually: **System Settings → Privacy & Security → Full Disk Access** → add your terminal. Without this the server exits immediately with `authorization denied`.

**2. Install the plugin.**

These are Claude Code commands — run `claude` to start a session first.

Install the plugin. No env vars required.
```
/plugin install imessage@claude-plugins-official
```

**3. Relaunch with the channel flag.**

The server won't connect without this — exit your session and start a new one:

```sh
claude --channels plugin:imessage@claude-plugins-official
```

Check that `/imessage:configure` tab-completes.

**4. Text yourself.**

iMessage yourself from any device. It reaches the assistant immediately — self-chat bypasses access control.

> The first outbound reply triggers an **Automation** permission prompt ("Terminal wants to control Messages"). Click OK.

**5. Decide who else gets in.**

Nobody else's texts reach the assistant until you add their handle:

```
/imessage:access allow +15551234567
```

Handles are phone numbers (`+15551234567`) or Apple ID emails (`them@icloud.com`). If you're not sure what you want, ask Claude to review your setup.

## How it works

| | |
| --- | --- |
| **Inbound** | Polls `chat.db` once a second for `ROWID > watermark`. Watermark initializes to `MAX(ROWID)` at boot — old messages aren't replayed on restart. |
| **Outbound** | `osascript` with `tell application "Messages" to send …`. Text and chat GUID pass through argv so there's no escaping footgun. |
| **History & search** | Direct SQLite queries against `chat.db`. Full history — not just messages since the server started. |
| **Attachments** | `chat.db` stores absolute filesystem paths. Every inbound image in a message is surfaced to the assistant as a local path it can `Read` (`image_path`, `image_path_2`, …). Outbound attachments send as separate messages after the text. |

## Environment variables

| Variable | Default | Effect |
| --- | --- | --- |
| `IMESSAGE_APPEND_SIGNATURE` | `true` | Appends `\nSent by Claude` to outbound messages. Set to `false` to disable. |
| `IMESSAGE_ALLOW_SMS` | `false` | Accept inbound SMS/RCS in addition to iMessage. **Off by default because SMS sender IDs are spoofable** — a forged SMS from your own number would otherwise bypass access control. Only enable if you understand the risk. |
| `IMESSAGE_ACCESS_MODE` | — | Set to `static` to disable runtime pairing and read `access.json` only. |
| `IMESSAGE_STATE_DIR` | `~/.claude/channels/imessage` | Override where `access.json` and pairing state live. |

## Access control

See **[ACCESS.md](./ACCESS.md)** for DM policies, groups, self-chat, delivery config, skill commands, and the `access.json` schema.

Quick reference: IDs are **handle addresses** (`+15551234567` or `someone@icloud.com`). Default policy is `allowlist` — this reads your personal `chat.db`. Self-chat always bypasses the gate.

## Tools exposed to the assistant

| Tool | Purpose |
| --- | --- |
| `reply` | Send to a chat. `chat_id` + `text`, optional `files` (absolute paths). Auto-chunks text; files send as separate messages. |
| `chat_messages` | Fetch recent history as conversation threads. Each thread is labelled **DM** or **Group** with its participant list, then timestamped messages (oldest-first). Omit `chat_guid` to see every allowlisted chat at once, or pass one to drill in. Default 100 messages per chat. Reads `chat.db` directly — full native history. |

## What you don't get

AppleScript can send messages but not tapback, edit, or thread — those require Apple's private API. If you need them, look at [BlueBubbles](https://bluebubbles.app) (requires disabling SIP).
